---
title: Reducing latency
url: https://platform.claude.com/docs/en/test-and-evaluate/strengthen-guardrails/reduce-latency
description: Reduce Claude's response latency by choosing a faster model such as Claude Haiku 5.5, trimming prompt and output tokens, and streaming responses.
---

Latency refers to the time it takes for the model to process a prompt and generate an output. Latency can be influenced by various factors, such as the size of the model, the complexity of the prompt, and the underlying infrastructure supporting the model and point of interaction.

<Note>
  It’s always better to first engineer a prompt that works well without model or prompt constraints, and then try latency reduction strategies afterward. Trying to reduce latency prematurely might prevent you from discovering what top performance looks like.
</Note>

***

## How to measure latency

When discussing latency, you might come across several terms and measurements:

* **Baseline latency:** This is the time taken by the model to process the prompt and generate the response, without considering the input and output tokens per second. It provides a general idea of the model’s speed.
* **Time to first token (TTFT):** This metric measures the time it takes for the model to generate the first token of the response, from when the prompt was sent. It’s particularly relevant when you’re using streaming (more on that later) and want to provide a responsive experience to your users.

For a more in-depth understanding of these terms, see the [glossary](https://platform.claude.com/docs/en/about-claude/glossary).

***

## How to reduce latency

### 1. Choose the right model

One of the most direct ways to reduce latency is to choose the appropriate model for your use case. Anthropic offers a [range of models](https://platform.claude.com/docs/en/models/overview) with different capabilities and performance characteristics. Consider your specific requirements and choose the model that best fits your needs in terms of speed and output quality.

For speed-critical applications, **Claude Haiku 5.5** offers the fastest response times while maintaining high intelligence. [Effort](https://platform.claude.com/docs/en/build-with-claude/effort) is its main control for speed and cost. See [Use effort to control thinking](https://platform.claude.com/docs/en/build-with-claude/prompt-engineering/prompting-claude-haiku-5-5#use-effort-to-control-thinking). The following example runs it at `low`, the cheapest and fastest level, and leaves room in `max_tokens` for thinking:

<CodeGroup>
  ```bash cURL
  # For time-sensitive applications, use Claude Haiku 5.5 at low effort
  curl https://api.anthropic.com/v1/messages \
    -H "x-api-key: $ANTHROPIC_API_KEY" \
    -H "anthropic-version: 2026-10-21" \
    -H "content-type: application/json" \
    -d '{
      "model": "claude-haiku-5-5",
      "max_tokens": 1024,
      "output_config": {"effort": "low"},
      "messages": [{"role": "user", "content": "Summarize this customer feedback in 2 sentences: [feedback text]"}]
    }'
  ```

  ```bash CLI
  # For time-sensitive applications, use Claude Haiku 5.5 at low effort
  ant messages create \
    --model claude-haiku-5-5 \
    --max-tokens 1024 \
    --output-config '{effort: low}' \
    --message '{"role": "user", "content": "Summarize this customer feedback in 2 sentences: [feedback text]"}'
  ```

  ```python Python
  client = anthropic.Anthropic()

  # For time-sensitive applications, use Claude Haiku 5.5 at low effort
  message = client.messages.create(
      model="claude-haiku-5-5",
      max_tokens=1024,
      output_config={"effort": "low"},
      messages=[
          {
              "role": "user",
              "content": "Summarize this customer feedback in 2 sentences: [feedback text]",
          }
      ],
  )
  print(next(block.text for block in message.content if block.type == "text"))
  ```

  ```typescript TypeScript
  const client = new Anthropic();

  // For time-sensitive applications, use Claude Haiku 5.5 at low effort
  const message = await client.messages.create({
    model: "claude-haiku-5-5",
    max_tokens: 1024,
    output_config: { effort: "low" },
    messages: [
      {
        role: "user",
        content: "Summarize this customer feedback in 2 sentences: [feedback text]"
      }
    ]
  });
  const textBlock = message.content.find((block) => block.type === "text");
  console.log(textBlock?.text);
  ```

  ```csharp C#
  AnthropicClient client = new();

  // For time-sensitive applications, use Claude Haiku 5.5 at low effort
  var parameters = new MessageCreateParams
  {
      Model = Model.ClaudeHaiku5_5,
      MaxTokens = 1024,
      OutputConfig = new() { Effort = Effort.Low },
      Messages = [
          new UserMessageParam
          {
              Content = "Summarize this customer feedback in 2 sentences: [feedback text]"
          }
      ]
  };
  var message = await client.Messages.Create(parameters);
  foreach (var block in message.Content)
  {
      if (block.TryPickText(out var textBlock))
      {
          Console.WriteLine(textBlock.Text);
          break;
      }
  }
  ```

  ```go Go
  client := anthropic.NewClient()

  // For time-sensitive applications, use Claude Haiku 5.5 at low effort
  message, err := client.Messages.New(context.TODO(), anthropic.MessageNewParams{
  	Model:     anthropic.ModelClaudeHaiku5_5,
  	MaxTokens: 1024,
  	OutputConfig: anthropic.OutputConfigParam{
  		Effort: anthropic.OutputConfigEffortLow,
  	},
  	Messages: []anthropic.MessageParam{
  		anthropic.NewUserMessage(anthropic.NewTextBlock("Summarize this customer feedback in 2 sentences: [feedback text]")),
  	},
  })
  if err != nil {
  	log.Fatal(err)
  }
  for _, block := range message.Content {
  	if textBlock, ok := block.AsAny().(anthropic.TextBlock); ok {
  		fmt.Println(textBlock.Text)
  		break
  	}
  }
  ```

  ```java Java
  AnthropicClient client = AnthropicOkHttpClient.fromEnv();

  // For time-sensitive applications, use Claude Haiku 5.5 at low effort
  MessageCreateParams params = MessageCreateParams.builder()
      .model(Model.CLAUDE_HAIKU_5_5)
      .maxTokens(1024L)
      .outputConfig(OutputConfig.builder()
          .effort(OutputConfig.Effort.LOW)
          .build())
      .addUserMessage("Summarize this customer feedback in 2 sentences: [feedback text]")
      .build();
  Message message = client.messages().create(params);
  IO.println(message.content().stream()
      .flatMap(block -> block.text().stream())
      .map(TextBlock::text)
      .findFirst()
      .orElse(""));
  ```

  ```php PHP
  $client = new Client();

  // For time-sensitive applications, use Claude Haiku 5.5 at low effort
  $message = $client->messages->create(
      maxTokens: 1024,
      messages: [['role' => 'user', 'content' => 'Summarize this customer feedback in 2 sentences: [feedback text]']],
      model: 'claude-haiku-5-5',
      outputConfig: ['effort' => 'low'],
  );
  foreach ($message->content as $block) {
      if ($block->type === 'text') {
          echo $block->text;
          break;
      }
  }
  ```

  ```ruby Ruby
  client = Anthropic::Client.new

  # For time-sensitive applications, use Claude Haiku 5.5 at low effort
  message = client.messages.create(
    model: Anthropic::Model::CLAUDE_HAIKU_5_5,
    max_tokens: 1024,
    output_config: { effort: :low },
    messages: [{ role: "user", content: "Summarize this customer feedback in 2 sentences: [feedback text]" }]
  )
  puts message.content.find { |block| block.type == :text }&.text
  ```

  ```rust Rust
  let client = Client::from_env()?;

  // For time-sensitive applications, use Claude Haiku 5.5 at low effort
  let prompt = "Summarize this customer feedback in 2 sentences: [feedback text]";
  let params = MessageCreateParams::builder()
      .model(Model::ClaudeHaiku5_5)
      .max_tokens(1024)
      .output_config(OutputConfig::new().effort(EffortLevel::Low))
      .messages([MessageParam::user(prompt)])
      .build();
  let message = client.messages().create(params).await?;
  println!("{}", message.text());
  ```
</CodeGroup>

For more details about model metrics, see [Models overview](https://platform.claude.com/docs/en/models/overview).

### 2. Optimize prompt and output length

Minimize the number of tokens in both your input prompt and the expected output, while still maintaining high performance. The fewer tokens the model has to process and generate, the faster the response will be.

Here are some tips to help you optimize your prompts and outputs:

* **Be clear but concise:** Aim to convey your intent clearly and concisely in the prompt. Avoid unnecessary details or redundant information, while keeping in mind that [Claude lacks context](https://platform.claude.com/docs/en/build-with-claude/prompt-engineering/claude-prompting-best-practices#be-clear-and-direct) on your use case and might not make the intended inferences if instructions are unclear.
* **Ask for shorter responses:** Ask Claude directly to be concise. If Claude is outputting unwanted length, ask Claude to [reduce its verbosity](https://platform.claude.com/docs/en/build-with-claude/prompt-engineering/claude-prompting-best-practices#communication-style-and-verbosity).
  <Tip>
    Because of how LLMs count [tokens](https://platform.claude.com/docs/en/about-claude/glossary#tokens) instead of words, asking for an exact word count or a word count limit is not as effective a strategy as asking for paragraph or sentence count limits.
  </Tip>
* **Set appropriate output limits:** Use the `max_tokens` parameter to set a hard limit on the maximum length of the generated response. This prevents Claude from generating overly long outputs.
  <Note>
    When the response reaches `max_tokens` tokens, the API cuts it off, perhaps mid-sentence or mid-word. This is a blunt technique that might require post-processing. It’s usually most appropriate for multiple-choice or short-answer responses where the answer comes right at the beginning.
  </Note>

Finding the right balance among prompt clarity, output quality, and token count might require some experimentation.

### 3. Stream responses

Streaming is a feature that allows the model to start sending back its response before the full output is complete. This can significantly improve the perceived responsiveness of your application, as users can see the model’s output in real time.

With streaming enabled, you can process the model’s output as it arrives, updating your user interface or performing other tasks in parallel.

Visit [Streaming messages](https://platform.claude.com/docs/en/build-with-claude/streaming) to learn about how you can implement streaming for your use case.

***

## Next steps

<CardGroup cols={2}>
  <Card title="Claude Cookbook: latency optimization on the Claude API" icon="book" href="https://platform.claude.com/cookbook/latency-optimization-latency-optimization">
    Follow a runnable notebook that builds a latency eval for a sample agent, applies one technique at a time, and checks that output quality stays above a threshold.
  </Card>

  <Card title="Reduce hallucinations" icon="shield" href="https://platform.claude.com/docs/en/test-and-evaluate/strengthen-guardrails/reduce-hallucinations">
    Minimize hallucinations in Claude’s outputs by allowing uncertainty, grounding responses in direct quotes, and verifying claims with citations.
  </Card>

  <Card title="Streaming messages" icon="bolt" href="https://platform.claude.com/docs/en/build-with-claude/streaming">
    Stream Messages API responses incrementally with server-sent events, including text, tool use, and extended thinking deltas.
  </Card>

  <Card title="Claude API skill" icon="terminal" href="https://platform.claude.com/docs/en/agents-and-tools/agent-skills/claude-api-skill">
    Run `/claude-api latency-optimize` in Claude Code to measure where your application waits for the Claude API, and to test changes that shorten the wait without lowering output quality.
  </Card>
</CardGroup>
