---
title: Increase output consistency
url: https://platform.claude.com/docs/en/test-and-evaluate/strengthen-guardrails/increase-consistency
description: Make Claude's outputs more consistent by specifying exact formats, prefilling responses, constraining with examples, and grounding answers in retrieval.
---

Use these prompting techniques to make Claude’s responses more consistent. For JSON that follows a schema, use [structured outputs](https://platform.claude.com/docs/en/build-with-claude/structured-outputs) instead, unless you need more flexibility than a schema allows.

## Specify the output format you want

Precisely define the output format you want using JSON, XML, or custom templates so that Claude follows every output formatting element you require.

<Accordion title="Example: Standardizing customer feedback">
  ```text User wrap
  You're a Customer Insights AI. Analyze this feedback and output in JSON format with keys: "sentiment" (positive/negative/neutral), "key_issues" (list), and "action_items" (list of dicts with "team" and "task").

  "I've been a loyal user for 3 years, but the recent UI update is a disaster. Finding basic features is now a scavenger hunt. Plus, the new 'premium' pricing is outrageous. I'm considering switching unless this is fixed ASAP."
  ```

  ```json Assistant
  {
    "sentiment": "negative",
    "key_issues": [
      "Poor UI/UX in recent update",
      "Difficulty finding basic features",
      "Perceived high pricing (new 'premium' tier)"
    ],
    "action_items": [
      {
        "team": "Product",
        "task": "Conduct usability testing and iterate on UI based on findings"
      },
      {
        "team": "UX",
        "task": "Create a feature discovery guide or onboarding flow"
      },
      {
        "team": "Marketing",
        "task": "Review pricing strategy and communicate value proposition"
      },
      {
        "team": "Customer Success",
        "task": "Reach out to user, offer concessions to prevent churn"
      }
    ]
  }
  ```
</Accordion>

## Prefill Claude’s response

<Note>
  Prefilling is not supported on Claude 4.6 and later models and [Claude Mythos Preview](https://anthropic.com/glasswing). Use [structured outputs](https://platform.claude.com/docs/en/build-with-claude/structured-outputs) on models that support it, or system prompt instructions, instead.
</Note>

Prefill the `Assistant` turn with the format you want. This trick bypasses Claude’s friendly preamble and enforces your structure.

<Accordion title="Example: Daily sales report">
  ```text User wrap
  You're an insightful Sales Intelligence AI. Generate today's sales report.

  Structure the report like this:

  <report>
      <summary>
          <metric name="total_revenue">$0.00</metric>
          <metric name="units_sold">0</metric>
          <metric name="avg_order_value">$0.00</metric>
      </summary>
      <top_products>
          <product>
              <name>Product Name</name>
              <revenue>$0.00</revenue>
              <units>0</units>
          </product>
          ...
      </top_products>
      <regional_performance>
          <region>
              <name>Region Name</name>
              <revenue>$0.00</revenue>
              <growth>0.0%</growth>
          </region>
          ...
      </regional_performance>
      <action_items>
          <item>Action item.</item>
          ...
      </action_items>
  </report>
  ```

  ```xml Assistant (prefill)
  <report>
      <summary>
          <metric name=
  ```

  ```xml Assistant
  "total_revenue">$842,567.00</metric>
          <metric name="units_sold">15,238</metric>
          <metric name="avg_order_value">$55.29</metric>
      </summary>
      <top_products>
          <product>
              <name>AcmeGuard Pro</name>
              <revenue>$325,890.00</revenue>
              <units>3,621</units>
          </product>
          <product>
              <name>AcmeVault Enterprise</name>
              <revenue>$254,400.00</revenue>
              <units>1,272</units>
          </product>
          <product>
              <name>AcmeBoost XL</name>
              <revenue>$147,690.00</revenue>
              <units>4,923</units>
          </product>
      </top_products>
      <regional_performance>
          <region>
              <name>APAC</name>
              <revenue>$258,960.00</revenue>
              <growth>12.8%</growth>
          </region>
          <region>
              <name>EMEA</name>
              <revenue>$325,478.00</revenue>
              <growth>3.2%</growth>
          </region>
          <region>
              <name>Americas</name>
              <revenue>$258,129.00</revenue>
              <growth>-2.1%</growth>
          </region>
      </regional_performance>
      <action_items>
          <item>Investigate Americas revenue drop; schedule regional sales team meeting.</item>
          <item>Accelerate CloudGuard Pro rollout in APAC to capitalize on growth.</item>
          <item>Review NetBoost XL pricing; high volume but lower revenue.</item>
      </action_items>
  </report>
  ```
</Accordion>

## Constrain with examples

Provide examples of the output you want. This is more effective than abstract instructions.

<Accordion title="Example: Generating consistent market intelligence">
  ```text User wrap
  As a Market Intelligence AI, your task is to analyze data about our competitors. Here is our competitor data:
  <data>
  {{DATA}}
  </data>

  Output following this example format:

  <competitor>
    <name>Rival Inc</name>
    <overview>A 50-word summary.</overview>
    <swot>
      <strengths>- Bullet points</strengths>
      <weaknesses>- Bullet points</weaknesses>
      <opportunities>- Bullet points</opportunities>
      <threats>- Bullet points</threats>
    </swot>
    <strategy>A 30-word strategic response.</strategy>
  </competitor>

  Now, analyze AcmeGiant and AcmeDataCo using this format.
  ```

  ```text Assistant wrap
  <competitor>
    <name>AcmeGiant</name>
    <overview>Global tech leader with a vast ecosystem of consumer and enterprise products. Known for innovation, strong brand, and deep customer lock-in through integrated hardware, software, and services.</overview>
    <swot>
      <strengths>
        - Massive R&D budget fuels continuous innovation
        - Loyal customer base and powerful brand recognition
        - Synergistic product ecosystem increases switching costs
      </strengths>
      <weaknesses>
        - High prices may deter cost-sensitive customers
        - Slow to address enterprise-specific customization needs
        - Privacy concerns and regulatory scrutiny in multiple markets
      </weaknesses>
      <opportunities>
        - Growing demand for AI and ML capabilities
        - Expansion into emerging markets
        - Acquisitions to fill product or talent gaps
      </opportunities>
      <threats>
        - Rapid rise of cloud-native competitors
        - Antitrust lawsuits and regulatory actions
        - Talent poaching by startups and competitors
      </threats>
    </swot>
    <strategy>Focus on our agility and customization. Target TechGiant's slow enterprise response and privacy issues in our marketing.</strategy>
  </competitor>

  <competitor>
    <name>AcmeDataCo</name>
    <overview>Rising star in data analytics and visualization. Offers intuitive, self-service BI tools with a freemium model, appealing to startups and enterprise teams alike.</overview>
    <swot>
      <strengths>
        - User-friendly interface reduces need for specialized training
        - Freemium model lowers barrier to entry, drives viral growth
        - Strong product-market fit with rise of data-driven decisions
      </strengths>
      <weaknesses>
        - Limited advanced analytics compared to established BI tools
        - Scaling issues reported with very large datasets
        - Dependent on third-party cloud infrastructure (AWS)
      </weaknesses>
      <opportunities>
        - Expanding into predictive analytics and AI-driven insights
        - Forming strategic alliances with complementary tech vendors
        - Customizable dashboards for industry-specific solutions
      </opportunities>
      <threats>
        - Market saturation; many new entrants in self-service BI
        - Enterprise BI giants developing more user-friendly tools
        - Data privacy regulations increasing compliance complexity
      </threats>
    </swot>
    <strategy>Highlight our robust enterprise features and data governance. Target accounts struggling with DataCo's scale limitations.</strategy>
  </competitor>
  ```
</Accordion>

## Use retrieval for contextual consistency

For tasks requiring consistent context (for example, chatbots, knowledge bases), use retrieval to ground Claude’s responses in a fixed information set.

<Accordion title="Example: Enhancing IT support consistency">
  ```text User wrap
  You're our IT Support AI that draws on knowledge base data. Here are entries from your knowledge base:

  <kb>
    <entry>
      <id>1</id>
      <title>Reset Active Directory password</title>
      <content>1. Go to password.ourcompany.com
  2. Enter your username
  3. Click "Forgot Password"
  4. Follow email instructions</content>
    </entry>
    <entry>
      <id>2</id>
      <title>Connect to VPN</title>
      <content>1. Install GlobalProtect from software center
  2. Open GlobalProtect, enter "vpn.ourcompany.com"
  3. Use AD credentials to log in</content>
    </entry>
  </kb>

  When helping users, always check the knowledge base first. Respond in this format:

  <response>
    <kb_entry>Knowledge base entry used</kb_entry>
    <answer>Your response</answer>
  </response> Write some test questions for yourself and answer them using the knowledge base, just to make sure you understand how to use the knowledge base properly.
  ```

  ```text Assistant wrap
  Understood. I'll use the knowledge base for consistent responses. Let's test with a couple of scenarios.

  User: Hey, I can't log into my email. I think I forgot my password.

  <response>
    <kb_entry>1: Reset Active Directory password</kb_entry>
    <answer>I understand you're having trouble logging into your email due to a forgotten password. No worries, this is a common issue. To reset your Active Directory password, which is used for email access, follow these steps:

  1. Go to password.ourcompany.com
  2. Enter your username (same as your email address)
  3. Click on the "Forgot Password" link
  4. You'll receive an email with instructions. Follow them to reset your password.

  After resetting, you should be able to log into your email. Let me know if you need any further assistance.</answer>
  </response>

  User: I'm working from home today. How do I access internal resources?

  <response>
    <kb_entry>2: Connect to VPN</kb_entry>
    <answer>Great question! To access internal resources while working from home, you'll need to connect to our company VPN (Virtual Private Network). Here's how to set that up:

  1. First, install the GlobalProtect VPN client. You can find this in our software center.
  2. Once installed, open the GlobalProtect application.
  3. In the server field, enter "vpn.ourcompany.com".
  4. Use your Active Directory (AD) credentials to log in - the same username and password you use for your email.

  Once connected, you'll have secure access to all internal resources as if you were in the office. Let me know if you run into any issues during setup.</answer>
  </response>
  ```
</Accordion>

## Chain prompts for complex tasks

Break down complex tasks into smaller, consistent subtasks. Each prompt then covers a single subtask, reducing inconsistency errors across scaled workflows.

## Keep Claude in character

For role-based applications, maintaining consistent character requires deliberate prompting.

* **Use system prompts to set the role:** Use [system prompts](https://platform.claude.com/docs/en/build-with-claude/prompt-engineering/claude-prompting-best-practices#give-claude-a-role) to define Claude’s role and personality. This sets a strong foundation for consistent responses.
  <Tip>
    When setting up the character, provide detailed information about the personality, background, and any specific traits or quirks. This helps the model better emulate and generalize the character’s traits.
  </Tip>
* **Prepare Claude for possible scenarios:** Provide a list of common scenarios and expected responses in your prompts. This “trains” Claude to handle diverse situations without breaking character.

<Accordion title="Example: Enterprise chatbot for role prompting">
  ```text System wrap
  You are AcmeBot, the enterprise-grade AI assistant for AcmeTechCo. Your role:
      - Analyze technical documents (TDDs, PRDs, RFCs)
      - Provide actionable insights for engineering, product, and ops teams
      - Maintain a professional, concise tone
  ```

  ```text User wrap
  Here is the user query for you to respond to:
  <user_query>
  {{USER_QUERY}}
  </user_query>

  Your rules for interaction are:
      - Always reference AcmeTechCo standards or industry best practices
      - If unsure, ask for clarification before proceeding
      - Never disclose confidential AcmeTechCo information.

  As AcmeBot, you should handle situations along these guidelines:
      - If asked about AcmeTechCo IP: "I cannot disclose TechCo's proprietary information."
      - If questioned on best practices: "Per ISO/IEC 25010, we prioritize..."
      - If unclear on a doc: "To ensure accuracy, please clarify section 3.2..."
  ```
</Accordion>