---
title: Reduce hallucinations
url: https://platform.claude.com/docs/en/test-and-evaluate/strengthen-guardrails/reduce-hallucinations
description: Minimize hallucinations in Claude's outputs by allowing uncertainty, grounding responses in direct quotes, and verifying claims with citations.
---

Even the most advanced language models, such as Claude, can sometimes generate text that is factually incorrect or inconsistent with the given context. This phenomenon, known as “hallucination,” can undermine the reliability of your AI-driven solutions. This guide explores techniques to minimize hallucinations and ensure Claude’s outputs are accurate and trustworthy.

## Basic hallucination minimization strategies

* **Allow Claude to say “I don’t know”:** Explicitly give Claude permission to admit uncertainty. This technique can drastically reduce false information.

<Accordion title="Example: Analyzing a merger and acquisition report">
  ```text User wrap
  As our M&A advisor, analyze this report on the potential acquisition of AcmeCo by ExampleCorp.

  <report>
  {{REPORT}}
  </report>

  Focus on financial projections, integration risks, and regulatory hurdles. If you're unsure about any aspect or if the report lacks necessary information, say "I don't have enough information to confidently assess this."
  ```
</Accordion>

* **Use direct quotes for factual grounding:** For tasks involving long documents (>20k tokens), ask Claude to extract word-for-word quotes first before performing its task. This grounds its responses in the actual text, reducing hallucinations.

<Accordion title="Example: Auditing a data privacy policy">
  ```text User wrap
  As our Data Protection Officer, review this updated privacy policy for GDPR and CCPA compliance.
  <policy>
  {{POLICY}}
  </policy>

  1. Extract exact quotes from the policy that are most relevant to GDPR and CCPA compliance. If you can't find relevant quotes, state "No relevant quotes found."

  2. Use the quotes to analyze the compliance of these policy sections, referencing the quotes by number. Only base your analysis on the extracted quotes.
  ```
</Accordion>

* **Verify with citations:** Make Claude’s response auditable by having it cite quotes and sources for each of its claims. You can also have Claude verify each claim by finding a supporting quote after it generates a response. If it can’t find a quote, it must retract the claim.

<Accordion title="Example: Drafting a press release on a product launch">
  ```text User wrap
  Draft a press release for our new cybersecurity product, AcmeSecurity Pro, using only information from these product briefs and market reports.
  <documents>
  {{DOCUMENTS}}
  </documents>

  After drafting, review each claim in your press release. For each claim, find a direct quote from the documents that supports it. If you can't find a supporting quote for a claim, remove that claim from the press release and mark where it was removed with empty [] brackets.
  ```
</Accordion>

***

## Advanced techniques

* **Chain-of-thought verification:** Use [thinking](https://platform.claude.com/docs/en/build-with-claude/thinking) with `display: "summarized"`, and review the summarized reasoning in the `thinking` blocks when an answer looks wrong. This can reveal faulty logic or assumptions.

* **Best-of-N verification:** Run Claude through the same prompt multiple times and compare the outputs. Inconsistencies across outputs could indicate hallucinations.

* **Iterative refinement:** Use Claude’s outputs as inputs for follow-up prompts, asking it to verify or expand on previous statements. This can catch and correct inconsistencies.

* **External knowledge restriction:** Explicitly instruct Claude to only use information from provided documents and not its general knowledge.

<Note>
  Remember, although these techniques significantly reduce hallucinations, they don’t eliminate them entirely. Always validate critical information, especially for high-stakes decisions.
</Note>